BSD 3-Clause License

Copyright (c) 2014, Nathan LaFreniere and other [contributors](https://github.com/puruvj/neoqs/graphs/contributors) All rights reserved.

Redistribution and use in source and binary forms, with or without modification, are permitted provided that the following conditions are met:

1. Redistributions of source code must retain the above copyright notice, this list of conditions and the following disclaimer.

2. Redistributions in binary form must reproduce the above copyright notice, this list of conditions and the following disclaimer in the documentation and/or other materials provided with the distribution.

3. Neither the name of the copyright holder nor the names of its contributors may be used to endorse or promote products derived from this software without specific prior written permission.

THIS SOFTWARE IS PROVIDED BY THE COPYRIGHT HOLDERS AND CONTRIBUTORS "AS IS" AND ANY EXPRESS OR IMPLIED WARRANTIES, INCLUDING, BUT NOT LIMITED TO, THE IMPLIED WARRANTIES OF MERCHANTABILITY AND FITNESS FOR A PARTICULAR PURPOSE ARE DISCLAIMED. IN NO EVENT SHALL THE COPYRIGHT HOLDER OR CONTRIBUTORS BE LIABLE FOR ANY DIRECT, INDIRECT, INCIDENTAL, SPECIAL, EXEMPLARY, OR CONSEQUENTIAL DAMAGES (INCLUDING, BUT NOT LIMITED TO, PROCUREMENT OF SUBSTITUTE GOODS OR SERVICES; LOSS OF USE, DATA, OR PROFITS; OR BUSINESS INTERRUPTION) HOWEVER CAUSED AND ON ANY THEORY OF LIABILITY, WHETHER IN CONTRACT, STRICT LIABILITY, OR TORT (INCLUDING NEGLIGENCE OR OTHERWISE) ARISING IN ANY WAY OUT OF THE USE OF THIS SOFTWARE, EVEN IF ADVISED OF THE POSSIBILITY OF SUCH DAMAGE.
